5 min read

Three trends blocking digital transformation

5 min read
31 min remaining

From cloud computing to generative AI, digital transformation has become a critical imperative for organizations seeking to remain competitive in today’s rapidly evolving technological landscape. However, despite significant investments in the tools, platforms and talent to support these initiatives, many IT and engineering organizations find themselves struggling to achieve tangible ROI.

In this chapter, we examine three critical trends blocking digital transformation–and what leaders can do about it.

Decreasing developer productivity

According to McKinsey, the average developer spends 17.3 hours each week (opens in new tab) dealing with technical debt, bad code and maintenance tasks like debugging and refactoring instead of building. This maintenance burden creates a vicious cycle where innovation becomes nearly impossible, as teams find themselves constantly fighting fires rather than shipping new features. Developer burnout accelerates as talented engineers lose motivation working on outdated systems that offer little opportunity for professional growth or creative problem-solving. The psychological impact extends beyond individual contributors to entire teams, creating a culture of resignation where “that’s just how things work here” becomes the default response to systemic inefficiencies.

Talent acquisition and retention

As software technology evolves at an exponential pace, expertise in older systems becomes increasingly scarce, with fewer technical professionals possessing proficiency in legacy programming languages and architectures. Meanwhile, young developers graduating from computer science programs have been trained on modern languages and cloud-native architectures, making positions that require old languages increasingly difficult to fill.

Rising technical debt and security risks

According to a recent survey conducted by Protiviti (opens in new tab), nearly 70% of organizations cite technical debt as a primary inhibitor on their ability to innovate. In specific industries, the numbers are much more stark, with 82% of biotechnology and 78% of financial services organizations citing technical debt as a blocker to new feature development.

Security vulnerabilities multiply as legacy systems no longer receive patches or updates from vendors who have long since moved on to newer technologies. Each unpatched vulnerability represents a potential entry point for malicious actors, with legacy systems often lacking the monitoring and security controls that modern architectures provide by default. Additionally, compliance requirements continue to evolve while legacy systems remain static, creating an ever-widening gap between what regulations demand and what systems can deliver.

As a result of this debt, financial services organizations struggle to implement real-time fraud detection on batch-processing systems, healthcare providers cannot meet interoperability mandates with siloed databases and retailers face customer data protection requirements that legacy architectures were never designed to support. Organizations find themselves trapped between the fear of change and the escalating risk of maintaining the status quo in an environment of increasing cyber threats and regulatory scrutiny.

The root cause: legacy engineering practices

Across industries, decades-old architectural decisions continue to constrain digital transformation initiatives. Documentation is often lost over time through staff turnover and organizational changes, leaving critical business logic trapped in code that few understand and even fewer can modify safely. The original designers and implementers have often moved on, taking with them the contextual knowledge that made these systems comprehensible.

As a result, organizations develop a culture of fear around touching “working” systems, where the definition of “working” often means “we’re afraid to verify if it actually works correctly.” This paralysis manifests in risk-averse behavior where teams know change is necessary but fear the potential consequences of attempting it, leading to a status quo that becomes increasingly untenable.

There has to be a better way.